Claude Code

Hand Claude a bug fix, test, or multi-day migration. You set its permissions. Steer and review from your desktop, terminal, IDE, Slack, or the web.

Available for macOS, Linux, and Windows.

acme-storefront/Fix the double-charge bug in checkout
We're seeing duplicate charges when customers double-click the pay button. Can you find and fix it?

I can reproduce it: the checkout form fires two POST /charges requests when the button is clicked twice before the first response lands. Tracing where the idempotency key should be.

just now

Root cause: createCharge() generates a new idempotency key per call instead of per checkout session, so the gateway treats the second click as a fresh charge. Fixing that and disabling the button while a charge is in flight.

just now
Extra high
acme-dashboard/Add a dark mode toggle to settings
Add a dark mode toggle to the settings page. Should remember the choice and follow the system default until they pick one.

There's already a ThemeProvider wrapping the app but it's hard-wired to light. I'll lift the mode into context, persist it to localStorage, and add a Light / Dark segmented control under Settings → Appearance.

just now
src/theme/ThemeProvider.tsx
10export function ThemeProvider({children}: {children: ReactNode}) {
11+ const prefersDark = useMediaQuery('(prefers-color-scheme: dark)')
12 const stored = localStorage.getItem('theme')
13+ const [mode, setMode] = useState(stored ?? (prefersDark ? 'dark' : 'light'))
14 
15+ useEffect(() => {
16+ localStorage.setItem('theme', mode)
17+ }, [mode])
18 
19 return (
20 <ThemeContext.Provider value={{mode, setMode}}>
21 {children}

Done — the Appearance section now has the toggle. Preview's on the right; flip it and the whole app should follow. Reduce-motion and density rows are stubbed so the page doesn't look bare.

just now
#112acme-dashboardclaude/settings-dark-mode-Xk4fq CI
Extra high

Get started with Claude Code

Team

Claude Code for every seat, with self-serve seat management and up to $500 per month in pooled API credits.

$20

Per seat / month if billed annually. For teams of 2 to 150.

Get Team plan (opens in new tab)

Enterprise

Everything in Team, plus Claude Security, usage and ROI analytics, role-based access, spend limits, and custom data controls. Learn more

Available on Team and Enterprise

See all features and pricing
  • Code Review
  • Claude Code on web and mobile
  • Claude Cowork
  • Claude Design, Slides, and Docs

Deploying through the API or a cloud provider? See your options

Usage limits apply. Prices shown don't include applicable tax. Price and plans are subject to change at Anthropic's discretion.

What Claude Code can take on

Claude Code builds the plan, asks clarifying questions, and handles work that runs for hours or days.

I'm new to this codebase. Can you explain it to me?

⏺︎ I'll analyze the Excalidraw codebase structure and provide a high-level overview.

⏺︎ Analyze(what: "Excalidraw codebase structure and provide a high-level overview of what it is, its main components, and how they're organized. Focus on understanding the project's purpose, architecture, and key features.")

Excalidraw is an open-source virtual whiteboard application with a hand-drawn style. It's designed for creating diagrams, wireframes, and collaborative drawings.

## Purpose
- Web-based drawing tool with infinite canvas
- Hand-drawn aesthetic with support for shapes, arrows, text
- End-to-end encrypted collaboration
- Works offline as a PWA (Progressive Web App)

## Architecture
The project is organized as a monorepo with these main components:

1. Core Package (packages/excalidraw)
- React component library for embedding Excalidraw in any application
- Handles drawing, rendering, and core functionality
- Uses roughjs for the hand-drawn style
- Includes export capabilities (PNG, SVG)

2. Web Application (excalidraw-app/)
- Full-featured web app at excalidraw.com
- Built on top of the core package
- Adds collaboration features, local storage, sharing

3. Support Packages
- common - Shared utilities and constants
- element - Element manipulation and type definitions
- math - Mathematical functions for drawing
- utils - General utility functions

4. Examples
- Integration examples (Next.js, browser script)
- Shows how to embed Excalidraw in different environments

5. Documentation (dev-docs/)
- API documentation
- Integration guides
- Component documentation

## Key Features
- Real-time collaboration with end-to-end encryption
- Export to various formats (PNG, SVG, JSON)
- Customizable drawing tools (rectangle, circle, arrows, freehand)
- Dark mode support
- Localization
- Library of shapes and components
- Arrow bindings and labels
- Image support

## Technology Stack
- React for UI
- TypeScript for type safety
- Firebase for collaboration backend
- Jotai for state management
- Vite for development and building
- IndexedDB/LocalStorage for offline storage

The architecture allows for both using Excalidraw as a component in other applications and as a standalone web application with additional features.
  • Code onboarding

    Claude Code maps and explains large codebases in a few seconds. It uses agentic search to understand project structure and dependencies without you having to manually select context files.

  • Turn issues into PRs

    Stop bouncing between tools. Claude Code works with GitHub, GitLab, and your command line tools to read issues, write code, run tests, and open pull requests. For Team and Enterprise plans using GitHub, Code Review checks pull requests for bugs, and Claude Ship (beta) helps get them ready to merge.

  • Run multi-hour refactors and migrations

    Claude Code is designed to follow imports across the repo, run your tests, and keep going when something breaks, checking with you when it needs a decision.

Meets you where you code

Claude Code
Opus · Claude Max
~/acme/apps
the login test fails in CI, can you fix it?
Bash(gh run view 482136 --log-failed)
FAIL login.test.ts: 401 Unauthorized
Update(src/auth/request.ts)
Added 1 line, removed 1 line
41 async function request(url) {
42 - const { token } = session
42 + const { token } = await refresh(session)
43 return fetch(url, withAuth(token))
44 }
The token expired mid-test. It now refreshes first.
✻︎ Baked for 14s

Start in your terminal

Super powerful terminal integration. Works with all your CLI tools alongside popular IDEs.

Or read the documentation

apps
can you add tests for @localizationUtils.ts?
Read src
Write src
import { getSymbol } from './localizationUtils';

describe('getSymbol', () => {
  it('finds the symbol for a code', () => {
    expect(getSymbol('EUR')).toBe('€');
  });
});
Pondering…
Queue another message…
Opus MediumlocalizationUtils.tsAuto

Integrate with your editor

A native extension for VS Code (+ Cursor, Devin Desktop), and a terminal plugin for JetBrains IDEs.

Fix menu focus
The Tab key skips the menu. Can you fix it?
Edited a file
Fixed. Tab reaches every link, and Escape closes the menu.
The mobile menu has the same bug. Fix it too?

Access anywhere

Quick access from browser, mobile app, or Claude on desktop. Great for parallel work or on-the-go coding.

Kick off coding tasks in Slack

What developers are saying

  • “Claude Code has dramatically accelerated our team's coding efficiency. I can now write EDA code in a notebook—pulling data, training a model, and evaluating it with basic metrics—and then ask Claude to convert that into a Metaflow pipeline. This process saves 1-2 days of routine (and often boring!) work per model.”

    Anton Biryukov, Staff Software Engineer

    Read story
  • “With Claude, we're not just automating customer service—we're elevating it to truly human quality. This lets support teams think more strategically about customer experience and what makes interactions genuinely valuable.”

    Fergal Reid, VP of AI

    Read story
  • “Claude Code is moving our team up a level: we decide what needs to happen, and smooth the process so it can build and verify end-to-end. A big part of my job now is to keep as many instances of Claude Code busy as possible.”

    Simon Last, Co-founder

    Read story

Connects with your favorite command line tools

Your terminal is where real work happens. Claude Code connects with the tools that power development—deployment, databases, monitoring, version control. Rather than adding another interface to juggle, it enhances your existing stack.

FAQ

You can access Claude Code with a Claude Pro, Max, or Ultra plan, a Team or Enterprise plan, or a Claude Console account. Download Claude Code and sign in with your respective Claude or Console credentials.

Claude Code can handle routine work like bug fixes and testing, and larger jobs like refactors and new features that are long-running and asynchronous.

You set the direction as the architect and orchestrator, and Claude Code does the work. Describe what you want and it plans, writes code, runs tests, and opens pull requests. It can work on several tasks at once, and surface decisions you need to make for it to keep going.

Claude Code runs in your terminal and works alongside your preferred IDE and development tools without requiring you to change your workflow. Claude Code can also use command line tools (like Git) and MCP servers (like GitHub) to extend its own capabilities using your tools.

Claude Code is designed to work within limits you set. Permission modes, allow and deny rules, and hooks decide what runs with or without your approval. In auto mode, safeguards check higher-risk actions before they run and block the ones they flag as risky. In independent evaluation, we and external red teams were not able to demonstrate a successful prompt injection attack against Claude Code in auto mode. Auto mode relies on classification systems and does not eliminate risk.

Claude Code works on macOS, Linux, and Windows. See full system requirements.

When used with a Claude Console account, Claude Code consumes API tokens at standard API pricing.

Yes. Pro, Max, Ultra, Team, and Enterprise users can access Claude Code on the Claude desktop app.

Fast mode is a high-speed configuration for select Claude models, delivering lower-latency responses at a higher cost per token. You can use it in Claude Code:

  • On consumption-based plans.
  • Via usage credits for users on subscription plans.

See the docs for supported models and pricing.