Claude Duet Research preview

Get back to what needs you

Claude Duet is a proactive agent that understands what needs your attention. It takes on tasks of all sizes, keeps working while you’re away, and waits for your ok when it matters.

Powered by Opus 5.5. Available in Pro and Max plans in the US.

Built for judgment

  • Claude Duet briefs you every morning, drafts next steps, then goes quiet until something needs you.

  • Send a message and it sets up a meeting or builds a dashboard, then shares when it’s done.

  • Your memory, skills, and apps from the Claude app are there from the first message, all in one thread.

Safe, secure, private

  • Claude Duet asks you before sensitive operations like sending messages or paying.

  • Approvals, logins, and safety checks run in your own cloud computer, so sensitive details stay private.

  • You can see what Claude Duet has done and is doing for you, and steer it.

Claude Duet is a helpful, proactive agent you hand off work to through messages. Tell it what you need and it works on its own computer in the cloud, using apps you connect. It messages you when it is done or needs a decision from you. While it’s always on, it uses good judgment when it reaches out and knows what can wait.

Message Claude Duet in the app like a teammate you trust, through text or voice with no prompts or setup. Your history is in one thread. It remembers what you said before, and returns finished work like a doc, sheet, or deck for your review.

Claude Duet uses your Claude account, including memory, skills, and connectors. The Claude app waits for you to open a chat, and you work on something alongside Claude. Claude Duet comes to you. It tells you what needs your attention each morning, takes tasks you hand it by message, and reaches out when one is done or needs your approval.

Claude Duet can send a morning brief, flag what needs you in your inbox and calendar, and draft replies for you to approve. It also takes on some of the work of running a business, like finding unpaid invoices and drafting the reminders, preparing payroll for you to review, and getting contracts ready to send. It can put together a brief, deck, or dashboard too.

Claude Duet is a research preview on a waitlist for Claude Pro and Max subscribers in the US. Team and Enterprise plans are not included yet.

During the research preview, Claude Duet shares your plan’s usage limits with the rest of Claude, and uses them differently than a typical conversation. Its background checks count toward those limits. Larger tasks, like building a financial model or a deck, require more model turns and background work.

Claude Duet is a standalone app for iOS and Android. On a computer, you can open it on the web at claude.ai.

Claude Duet is a research preview. It may misread a thread or miscalibrate what’s urgent, and it can miss something that arrives between checking in with you.