Claude Science (beta)

Your research partner for rigorous science

Claude Science runs analyses, searches databases, and traces every step from data wrangling to publication, so you can spend time on science.

Used the Claude Science app before? Move your work to Claude

Claude Science isn’t going away. It’s moving into Claude. Access to the standalone Claude Science app ends December 16 (January 8 for Enterprise). Your projects won’t be deleted, but they won’t move unless you take action.

View figures, proteins, structures, and molecules natively, with every result designed to be reproducible and traced to its code.

Interactive demo: Rich scientific artifacts, fully reproducibleInteractive demo — open this page on a larger screen to try it

Figures, tables, and notebooks include the exact code and environment that produced them, so they can be reproduced, edited, or defended months later.

Inspect proteins, alignments, genomic tracks, chemical structures, and PDFs in their native form, with no extra installation required.

A background reviewer flags incorrect citations, untraceable numbers, and figures that don’t match their underlying code.

Annotate a figure to request edits or ask a question. The agent reads the code that produced it and edits directly.

Write up results alongside the analysis that produced them, with rendered Markdown and LaTeX previews.

Builds environments and manages compute on your laptop, your cluster, or GPUs.

Interactive demo: Manages your compute and scales on demandInteractive demo — open this page on a larger screen to try it

Claude manages the environments each analysis needs, whether on your laptop, a Linux box, or an HPC login node.

Writes batch scripts, then submits and manages jobs on your own machine or remote compute cluster.

Variables, dataframes, and loaded models stay in memory across the whole analysis, so iteration is fast.

Connects to databases and tools your lab needs, so you can start work in your field right away.

Interactive demo: Domain-ready on day oneInteractive demo — open this page on a larger screen to try it

Genomics, single-cell, proteomics, structural biology, cheminformatics, and more. Reads literature and can query 60+ scientific databases, so you pull what you need without learning each one.

Save any pipeline as a reusable skill, or connect to your lab’s preferred tool with a connector, and every future session inherits it automatically.

Includes fully sourced indication dossiers available today, and a growing set of skills that build the case behind every program.

Claude Science is pre-configured for every major domain in life sciences. When a project spans disciplines, it can help solve hard problems.

Single-cell RNA-seq analysis — interactive demoInteractive demo — open this page on a larger screen to try it

Single-cell RNA-seq analysis

Cluster and annotate millions of cells across tissues, surface marker genes, and trace every figure back to the code that made it.

Works with your stack

Connectors bring your internal APIs, ELNs, and bespoke pipelines into the workflow, so Claude works with the tools your lab already runs.

No. Access to Claude Science is moving from the standalone Claude Science desktop app into Claude. Learn more (opens in new tab) about the move and how to bring over your projects from the app.

Your previous work from the Claude Science desktop app is still stored on the computer or server you used to access the app. From that same device, visit claude.ai/move-claude-science (opens in new tab) and follow the steps to select which Claude Science app work you’d like to add to Claude. On Team and Enterprise plans, your admin may need to set this up first. Adding work uploads a copy to your Claude account. The originals stay where they are. Because your work is stored on your own computer or server, you can add your Claude Science app work to Claude even after access to the app ends.

No. Claude Science, now in public beta, runs on the Claude models already included in your plan. It adds scientific skills and tools, and connects to databases and computing resources, so you can run full analyses with Claude.

The same safeguards apply. As in other Claude products, some sensitive life sciences requests may go to a different Claude model. Research organizations can apply for expanded access through our Life Sciences Verification Program (opens in new tab).

General AI assistants can discuss and write about scientific topics, but they typically can’t run a pipeline, navigate scientific databases, orchestrate cluster jobs, or keep track of what happened in a previous session. Claude Science manages compute environments, generates interactive artifacts, and saves provenance on every result. Its life sciences plugin includes analysis skills and tools for genomics, single-cell, proteomics, structural biology, cheminformatics, and more. It can connect natively to dozens of scientific databases and domain-specific open models.

Claude Science is designed to work with what you’ve already built. Connect your existing tools, ELNs, and internal systems through connectors, skills, and plugins. Bring your own scripts—it can read, run, and build on existing Python, R, and shell workflows without requiring you to rebuild anything from scratch.

No. Claude Science is the workbench where specialized tools work together. Scientific tools, platforms, and domain-specific open models can connect via plugins.

Claude Science runs in Claude, so your chats and files are stored under the same data policies as the rest of your Claude account. On Team and Enterprise plans, by default, we don’t use your inputs or outputs to train our models (opens in new tab). On Free, Pro, Max, and Ultra plans, you can view your settings at Settings > Privacy. See how we handle data for Team and Enterprise plans (opens in new tab) and for Free, Pro, Max, and Ultra plans (opens in new tab). Contact sales to discuss your team’s specific needs.

Access Claude Science (opens in new tab) directly through Claude. You can configure Claude Science’s code execution tools to run isolated on your local computer, in Anthropic’s cloud, in a lab Linux box, an HPC login node, or on your own compute cluster.

Provenance is the record of how a result was made. Artifacts you create in Claude Science include the exact code behind them and the environment that code ran in. That record is designed to let anyone on your team reproduce your results months later. Before you see results, a background reviewer can look for claims it can’t trace to evidence and flag what it finds.

Yes. Claude Science is in beta on Pro, Max, Ultra, Team, and Enterprise plans. Team and Enterprise users need their admin to enable it first.

Yes. The discounted Claude Team plan for scientists includes access to Claude Science, and is available to active scientists at academic and nonprofit research institutions around the world. Eligibility is verified through the group's principal investigator.

If you are a for-profit company, contract research organization, or industry R&D team, please see our Team and Enterprise plans.

Yes. Claude Science is available on the Enterprise plan with SSO, SCIM provisioning, custom roles, usage analytics, Compliance API, and control over features like connectors, skills, remote compute, package mirrors, and more. It’s currently in beta, so admins should review the documentation (opens in new tab) before rolling out. Contact sales to discuss your team’s requirements.

Start with the documentation (opens in new tab). It covers getting started, connecting your tools and compute, and admin setup for Team and Enterprise.