Webinar (on demand)
Next

Claude Security

Putting Claude to work for defenders.

Watch on-demand

Claude Security

From scan to fix, done seamlessly

Claude scans your codebase with Claude Mythos 5.1, validates findings, and suggests patches you can review and approve. Available in public beta for Claude Enterprise.

Contact sales
Read the tutorial
Play video

How teams use Claude Security

Claude reasons through your code like a skilled security researcher. It understands context, traces data flows, and catches vulnerabilities that pattern-matching tools miss. Then it suggests a fix.

Scan your code in parallel

Claude Security understands context, traces data flows across files, and identifies complex, multi-component vulnerability patterns that traditional scanners might not detect.

Validate findings

Every finding goes through an adversarial verification pass. Claude challenges its own results before surfacing them. More real issues get reported, and fewer false positives waste analyst time.

Review and patch 

Claude detects issues and proposes fixes. Every finding includes a recommended patch for teams to review and approve. Fix vulnerabilities quickly rather than adding them to a growing backlog.

Claude Security Plugin for Claude Code now in beta.

Scan, validate, and patch directly inside Claude Code while keeping all code inside your environment.

Learn more

Built for security teams, used by Anthropic

Transparency and visibility

See details about every finding: the vulnerability, why it matters, and the proposed fix

Targeted patches

Suggested fixes that maintain your code's structure and style

Fits your existing workflow

Push findings via webhooks to Slack or Jira, export for audit, and schedule recurring scans

Full remediation control

Teams stay in control, with every patch requiring human review and approval

Powered by Claude Mythos 5.1

Scan your codebase with our most cyber-capable model

Security resources

Contact sales
Read the tutorial

FAQ

Admins can enable Claude Security in the admin console. See the getting started guide for setup steps.

The Claude Security plugin is now available in beta for all Claude Code users.

Claude Security scans now run on Claude Mythos 5.1 for all Enterprise customers. You get Mythos-quality vulnerability findings without needing direct access to the model.

Connect a GitHub repository and Claude Security scans it with Claude Mythos 5.1. Validated findings come back with confidence ratings and suggested patches, which you can open in Claude Code on the web and fix using the models available in your account.

‍Scans powered by Claude Mythos 5.1 are only available in the Claude Security app on Claude.ai. The Claude Security plugin for Claude Code only uses the models available in your Claude Code account.

Claude can make mistakes, so you should always review proposed patches before applying them, especially for critical systems.

Claude Security focuses on high-severity vulnerabilities including memory corruption, injection flaws, authentication bypasses, and complex logic errors that pattern-matching tools typically miss. It's particularly effective at finding context-dependent vulnerabilities that require understanding code across multiple files.

Traditional tools often use rule-based pattern matching, which catches known vulnerability patterns but can produce high false positive rates and miss complex issues. Claude Security reasons through your code like a security researcher. It can read Git history, trace data flows, and understand business logic to find real vulnerabilities and generate real fixes.

Yes. Claude Security is built to feed into the tools your team already uses. Send findings to Slack, Jira, or any ticketing system via webhooks, or export results as CSV or Markdown for tracking and audit. Documented dismissals carry forward, so triage decisions made in Claude Security stay visible wherever your team works.

Yes to both. You can scope a scan to a specific directory, and you can configure scheduled scans for ongoing coverage without manual kickoffs.

Prev
Next