Claude Ship

PRs that keep up with your code

Open a pull request and get back to building. Claude can now review pull requests, handle fixes, and apply your team’s approval policy. Developers spend time on what needs human judgment.

Claude Ship is available in beta to Claude Team and Enterprise plans. Compare plans.

Not an admin? Try in Claude Code

  • “We have had numerous cases where Claude Code Review caught real issues before a human reviewer got to the pull request, and PR Steward helped the contributor fix them. Our reviewers were already using Claude Code to keep up with the volume, so having Code Review, PR Steward and Claude Approvals start automatically when a pull request opens makes that simpler. We keep a human in the loop, and the human’s time now goes to the changes that need it.”

  • “PR Steward is helping teams in our pilot spend less time working through code review feedback and more time building. We can tailor it to our teams’ processes, including how it suggests changes and organizes feedback. That flexibility has made it a useful part of the development workflow.”

Put Claude Ship to work after a pull request opens. It reviews the code, works on bugs and failing checks, then brings in your team to sign off where your policy calls for it.

Code Review

Code review your team can trust

Code Review uses multiple agents to find bugs that can break production. It posts findings that state the problem, the trigger, and the fix in a few sentences.

  • Quick, standard, and deep review levels by repo
  • Findings ranked Important, Nit, or Pre-existing
  • Tune what gets flagged with REVIEW.md

PR Steward (Beta)

Red PRs back to green

PR Steward works on review feedback, failing checks, and merge conflicts in the cloud, so review doesn’t wait for a developer to come back. PR Steward is designed to leave approving and merging to your team. Use branch protection to require the approvals you want before anything merges.

  • Acts on feedback from Code Review, other review tools, and human reviewers
  • Keeps pull requests up to date as the main branch changes
  • Starts on its own, or only when a developer asks

Approvals (Beta)

Your rules decide who signs off

Write your policy as a file in your repo. Claude can approve routine changes where your policy allows, and riskier ones can wait for the people you name.

  • Go beyond file paths with classifiers you define
  • Set how many people each change needs
  • Require a person on sensitive code, and choose whether the author counts

Add one agent at a time, starting on one repo.

Start with Code Review

Connect a GitHub repo and set a monthly spend limit. See your average cost per review, then add more repos.

Add PR Steward

Start in Manual mode, where a developer comments to start it. Turn it on by default once your team trusts it.

Add your approval policy and expand across your organization

Start in observe mode, where Claude Approvals posts its decision but approves nothing. When it matches your reviewers, enforce it, require the check in GitHub, and add more repos.

Not an admin? Start your own pull requests in Claude Code with /ship

Run in Claude Code on a change you’ve made. Claude reviews your change and works on feedback and failing checks to help get it ready to merge. What can merge depends on your permissions and your repository’s branch rules. When your team wants this under one policy, an admin can turn on Claude Ship.

Claude Code for Enterprise

Security, admin controls, and spend management for engineering orgs.

Claude Ship helps automate pull requests on GitHub. Three agents do the work: Code Review, PR Steward, and Claude Approvals. They can review PRs, work on fixes, and approve the ones that your team’s policy allows, whether a person or a coding agent wrote the code. Claude Ship uses AI and may miss bugs, security vulnerabilities, or other issues.

Claude Code helps a developer write code. Claude Ship works after the pull request opens, in the repos you turn it on for. Using Claude Ship does not require using Claude Code.

No. You adopt each one separately, repo by repo. One dependency: an approval policy that uses Claude’s review also runs Code Review on that repo.

Nothing, until you add one of the new agents. PR Steward stays off until an admin turns it on, and Claude Approvals runs only on repos with a policy file. If that policy uses Claude’s review, it decides when Code Review runs on that repo. Policies that use Claude’s review start billed Code Reviews, in observe mode too.

Your team, in the policy file. It says which changes need a person, how many, and whether Claude’s approval counts.

Claude Team and Enterprise customers using GitHub. It’s not available to organizations with Zero Data Retention, the HIPAA configuration, or customer-managed encryption keys. Find more detailed information in our documentation.

Claude Ship is usage-based. Admins can set spend limits for Code Review and PR Steward. To size it, pilot on a few repos with caps set first. Claude Approvals has no base charge, but classifiers in a policy are billed on the tokens they use, and a policy that uses Claude’s review triggers a billed Code Review, even in observe mode.