Claude Cowork
The work behind your best work
Claude Cowork completes tasks you can steer from anywhere. Give it a goal, and it works across your files and tools. You come back to polished work for your review.
Claude Cowork is now part of Claude. Some organizations still have it separately. Read what changed.
Claude Cowork is now part of Claude. Just ask for what you need. When a task calls for working with your files, Claude brings in Cowork’s capabilities automatically.
Claude Cowork takes on your tasks
Works directly in folders and tools you choose, and runs your task to deliver work for review. No need to copy from a chat or paste into files.
Say what, not how
Tell Claude what you need, not how. It opens browsers for web tasks and takes over your screen only when it has to.
See the work as it happens
Claude shows each step: the files it opens, tools it uses, and choices it makes. Follow along from anywhere, and redirect it if you need to.
Your work follows you
Claude Cowork runs on web, desktop, and mobile and is the same Claude, wherever you work. Start at your desk, pick it up on your phone.
Claude works when you don’t
Close your laptop, it keeps going. Schedule a task for any cadence, and it runs unattended. You come back to your deck, spreadsheet, or research.
More than one thing at a time
Big projects are split into chunks that run together. While it drafts, it researches and organizes at the same time. You review polished work.

A built-in browser for Cowork
When a task requires opening a site, reading a page, or filling a form, Claude opens a browser in the Cowork side panel instead of yours while you keep working.
- No installation needed.
- Separate from your own browser, logins, and tabs.
- Sign in once for every session, or import cookies to stay signed in to your browser (Chrome, Edge, and Firefox on macOS; Firefox on Windows and Linux).
Available in the Cowork desktop app on Pro, Max, Ultra, and Team plans. Enterprise admins manage it in Organization settings → Cowork.
Prompt
Every Monday morning, build last week's marketing readout. Pull web views and signups from Amplitude, and the newsletter, social, and webinar numbers from Marketing/Channel-tracker in Drive. Compare everything to the week before. Slide one: company name and the week. Slide two: awareness metrics with anything that moved more than 10% flagged. Slide three: consideration metrics, same flags. Note any trend worth watching and anything you couldn't pull. Save to Marketing/Weekly in Drive.
Plugins
Schedule recurring reports, ready for review
Schedule a report once and get it daily, weekly, or monthly. Claude pulls the numbers, compares them to the period before, and builds the deck, so Monday starts with the readout instead of the assembly.
Reconcile data in spreadsheets
Hand off recurring close work. Point Claude at the folder of regional exports and budget files, and come back to a working spreadsheet with variances flagged and a note on what didn't reconcile.
Get a first-pass review of every contract at once
Hand off first-pass contract review. Point Claude at the folder of inbound agreements and your playbook, and come back to a memo per contract with each departure it identifies cited to the clause, and the gaps your playbook doesn't cover marked for you for your review.
Analyze every objection you’ve heard this quarter, in one place
Hand off the read-back. Point Claude at a quarter of call notes and come back to a memo on where every open deal stands, what the customer said was blocking it, and which objections keep coming up, each one quoted from the note it came from.
Plugins bundle your tools, knowledge, and workflows into a single install so Claude shows up as a specialist from day one.
Skills
Domain knowledge and best practices baked in
Tools
Claude connects to the tools you already use
Sub-agents
Specialized agents that handle specific tasks end-to-end
Claude Cowork for marketing
See how Anthropic uses Claude Cowork to gather weekly reviews on a schedule.
Claude Cowork for sales
See how Anthropic uses Claude Cowork to research any account before the first call.
Claude Cowork for legal teams
See how Anthropic uses Claude Cowork to answer questions on past decisions.
Claude Cowork takes real actions on your files and in connected tools. Enterprise admins can configure permissions to customize security according to their needs.
You decide what Claude can access
You choose the folders and tools. Claude is designed to work only within what you choose. Deleting anything needs your approval.
Claude asks before acting
Enable permissions settings, so Claude shows its plan and waits for your approval before anything significant. Redirect, or stop anytime.
For Teams & Enterprise
Admins set access by team, manage spend limits, and control tool permissions by department. Activity streams to your SIEM through OpenTelemetry.
Runs where your data lives
Use a Claude account or your own cloud provider: Access Claude through Amazon Bedrock, Gemini Enterprise Agent Platform, or Microsoft Foundry.
“In most AI chat tools, you'd query Slack, then query Databricks, then manually stitch the results together. Cowork can do all of that in a single pass. That's a fundamentally different kind of capability.”
“Cowork helps teams do work at a scale that was hard to justify before. The human role becomes validation, refinement, and decision-making. Not repetitive rework.”

“Our biggest operational pain point wasn't access to information; it was that it was scattered across many tools. Cowork hasn't changed what we do but it has changed how we do it.”
“Now I can write the idea down in Cowork, and Claude will go investigate, build me a document, and I have all the information I need.”
“Cowork gives us the ability to schedule and run tasks even when people are offline, taking busywork off their plates so they can focus on actually being marketers.”
Choose a plan, then start using Claude Cowork.
Pro
Claude Cowork is included in your Pro plan. Perfect for quick tasks like organizing a folder or pulling together a short report.
$17
Per month with annual subscription discount ($200 billed up front). $20 if billed monthly. Claude Cowork consumes limits faster than Chat. For heavy usage, consider upgrading.
Max
Claude Cowork is included in your Max plan. Great value for everyday use on longer, more complex tasks.
$100
Per month
Ultra
Even more Claude Cowork included in your Ultra plan. Best for power users who hand off work throughout the day.
$200
Per month
Usage limits (opens in new tab) apply. Prices shown don’t include applicable tax. Price and plans are subject to change at Anthropic's discretion.
Team
Claude Cowork and the Slack plugin are included in your Team plan standard and premium seats. Includes self-serve seat management and extra usage of the API rates.
$20
Per seat / month. For teams of 2 to 150.
Enterprise
Claude Cowork is included in your Enterprise plan. Admin controls, usage analytics, Analytics API and OpenTelemetry observability available.
Usage limits (opens in new tab) apply. Prices shown don’t include applicable tax. Price and plans are subject to change at Anthropic's discretion.
Cowork is where you hand Claude real work. It runs on desktop, with web and mobile. Claude works in the files and tools you choose and completes multi-step tasks from start to finish. You define the goal. Claude figures out how to get there.
Every conversation starts as a chat. When a task needs it, Claude uses Cowork’s capabilities, with permission to read, edit, and create files you choose, so it can complete the task rather than just describe how to do it. The unified experience is rolling out across plans; until it reaches your account or organization, you’ll find Cowork next to Chat.
Claude Code is built for software engineering — writing, debugging, and shipping code. It's available as a terminal tool, desktop app, web interface, and mobile app, with integrations for GitHub and popular IDEs like VS Code and JetBrains.
Cowork is built for non-coding knowledge work — research, analysis, document creation, and other multi-step tasks. It uses the same agentic approach as Claude Code.
Yes. Start a task from your phone, and Claude keeps working in the cloud even when your laptop is closed. Check in, redirect, or review the result from anywhere. Available in Pro, Max, Ultra, and Team plans automatically. Enterprise plans can opt in.
Computer use lets Claude interact directly with your screen to open apps, navigate your browser, or run tools. Claude reaches for your plugins and integrations first, falls back to your browser when needed, and only uses your screen as a last resort. This matters because using a direct integration is faster and more precise than navigating through the screen.
When Claude does interact with your screen, it is designed to ask permission before accessing each application. You can see what it's doing and can stop it at any step. Computer use is in research preview for both Cowork and Claude Code.
Cowork can understand the following file types:
- Documents and text: Word documents (.docx, .doc), PDF files (.pdf), Plain text (.txt), Markdown (.md), HTML (.html), JSON (.json), CSV (.csv), TSV (.tsv)
- Spreadsheets: Excel files (.xlsx, .xls, .xlsm)
- Presentations: PowerPoint files (.pptx, .ppt)
- Images: Common formats like .png, .jpg, .jpeg, .gif, .svg, .webp
- Data and config: YAML (.yaml, .yml), XML (.xml), TOML (.toml)
- Notebooks: Jupyter notebooks (.ipynb)
- Code files: Pretty much any programming language: Python (.py), JavaScript (.js), TypeScript (.ts), React (.jsx, .tsx), Java, C/C++, Go, Rust, Ruby, PHP, SQL, shell scripts, etc.
You can also use plugins to view additional files.
Yes, agentic tasks consume more capacity than regular chat. Claude coordinates multiple sub-agents and tool calls to complete complex work.
Yes. Admins can toggle Claude Cowork off for their organization anytime in Admin Settings (opens in new tab). Manage Cowork access across teams with role-based access controls.
No. Cowork runs on web and mobile.
The desktop app adds what web and mobile can't reach: the folders and applications on your own computer. If that's where your work lives, start there.
Download the desktop app and hand off your first task in minutes.
