Claude Design
Design your idea with Claude
Describe a visual and Claude builds a first version, on brand. Refine, share, or hand off to the tools you use. You're the designer, start to finish.
Prompt
Find my weakest revenue month from last year and plan a promo to address it. Draft the strategy, generate the campaign assets in Canva, segment my list in HubSpot, and stage the send. Show me everything before anything goes out.
Connectors
Run your next campaign to grow your business
Dig into your numbers in Intuit QuickBooks, plan a promotion to get sales up, generate branded assets in Canva, and get your next campaign staged in HubSpot. You decide what goes out and when.
Turn a proposal into a one-pager
Make something a prospect actually wants to open, without waiting on a design queue, while staying on brand.
Mock up the flow before it’s a ticket
Turn a rough idea into a clickable flow your team can react to, before anyone writes a spec.
Idea to visual in minutes
Tell Claude what you need. It builds a first version you can react to, and you refine until it's yours.
Build in your design system
Import from GitHub, design files, or your local codebase so Claude can build with your real components. The output looks like your company, not a template.
Move between Claude Design and Claude Code
Pull in your design system from Claude Code using /design-sync or work directly in Claude Code with /design.
Fine-grained control
Comment on any element, edit text directly, or use the adjustment sliders Claude creates to tune spacing and color. Use rich layout controls for quick visual and aesthetic shifts, including to drag, resize, and align elements directly.
From the canvas to the tools you use
Export reliably to PDF and PowerPoint or send your work to the apps you already use—the list of connectors now includes Adobe, Canva and more.
Share a link
Every artifact gets a link, private by default until you're ready.
Export it
Download into common file types, including PowerPoint, PDF, or HTML.
Pass it on
Send visuals and slides on to the tools you already use and keep going there.
“Adobe’s mission is to empower everyone to create — wherever they choose to work. We're excited to build on our Anthropic collaboration, making it possible for anyone to start their concepts in Claude and use the Adobe for creativity connector to take social posts, presentations, flyers and more from draft to done in Adobe Express. Marketers can also turn an idea from Claude Design into a personalized, on-brand website or email campaign ready to deliver to customers in just a few clicks with Adobe Experience Manager and Adobe Journey Optimizer.”
“At Lovable, we believe the people closest to a problem should have the power to solve it themselves. Through our partnership with Claude Design, we're excited to see even more people sketching out solutions for the world around them. Now they can seamlessly bring those ideas to life inside Lovable as production-ready applications.”
“Replit and Anthropic share a belief that anyone, anywhere should be able to bring their ideas to life with AI. Our mutual goal is to meet builders wherever ideas begin. The Claude Design MCP integration is a natural next step: builders can now design on-brand apps in Claude Design and build, refine, and ship them in Replit, all in one seamless experience.”
“Miro is where teams come together to turn ideas into impactful decisions, on a shared canvas built for collaboration. Connecting with Claude Design means a concept can land on that canvas early, ready for the whole team to refine and build on together. It's been great working with Anthropic to make that first step from idea to alignment feel effortless.”
“Wix has always been a home for designers - we're now excited to be taking that one step further with Anthropic. Claude Design connects seamlessly to Wix Headless, giving designers a straight path to Wix's backend infrastructure without leaving their creative process. The design community can now take their UX vision from first sketch to a fully functional, scalable product - exactly the way they imagined it.”
“At Vercel, we're focused on shortening the path from idea to production. That's why we like Claude Design. Designers and developers can take a first concept all the way to a polished, on-brand interface, then push it straight to Vercel to ship.”
“Generating a deck is the easy part now; making it yours has always been the hard part. Connecting Claude Design to Gamma closes that gap, we built this with Anthropic so anything you design in Claude can move straight into Gamma, fully editable, the moment you want to take it further.”
You can now use Claude Design in any conversation with Claude, including in Claude Code and the Artifacts tab, with Claude Tag coming soon. All of its features, including on-canvas editing, come with it.
The standalone site at claude.ai/design closed on December 14, 2026. Learn how to move your work.
Import from your codebase, or DOCX, PPTX, and XLSX files. Export to PPTX, PDF, or HTML, hand off to Claude Code, or send to the apps you already use daily. Learn more about available destinations to send to in the Help Center.
Bring in one or several design systems from a GitHub repo, design files, or raw uploads. Claude builds with your components, checks its output against your design system, and makes corrections before you see it. For larger teams, an admin role can approve one standard system and lock down edits, so the work can match your company guidelines.
Claude Design connects with Adobe, Canva, Gamma, Lovable, Miro, Replit, Vercel, and Wix, so your designs, prototypes, and files move between the tools your team already uses.
Yes. Admins can lock a team to a single approved design system to help keep designs on brand no matter the user.
From your Claude Code session on desktop or from the terminal, ask Claude to turn your idea into a design, or use /design to create, edit, and sync design projects.
The new, integrated Claude Design has a revamped Design Systems feature, which you can manage in Settings > Design Systems. To bring an existing design system over, move it from the Artifacts page in Claude. Learn how to move a design system. After the move, choose “Finish setting up” and Claude reorganizes the files so you can preview and edit them. This can’t be undone. Each design system becomes an artifact Claude can use in any conversation, including in Claude Code. You can create a design system using Claude Code, which works best for organizations with existing React design systems, or in any conversation with Claude, which works best for brand design systems with fonts, colors and brand guidelines. Learn more.
Claude Design, Claude Slides, Claude Docs, Claude Whiteboards, and Claude Sheets come with every plan, Free included. Claude Whiteboards and Claude Sheets are rolling out now, so you may not see them yet. On the Free plan, boards can’t be shared by link or invite.
Paid plans add Claude Data.
Team and Enterprise also get Claude Motion. See pricing for what’s in each plan.
Claude Design, Claude Slides, Claude Docs, and Claude Data are on by default today. Claude Sheets, Claude Whiteboards, and Claude Motion will be on by default starting January 6, 2027, and admins can turn them on sooner or keep them off. The exceptions are organizations that are HIPAA-enabled, have organization-wide zero data retention (ZDR), or use customer-managed encryption keys (CMEK). Nothing turns on by default there, and some types aren’t available. Claude Whiteboards also isn’t available to organizations with K-12 terms or a hybrid deployment.
Artifacts, including work made with Claude Design, Claude Slides and Claude Docs, count toward your plan's usage limits, like the rest of your work with Claude. Larger requests, like a full deck or design, use more of your limit than a typical message. See the Help Center for current details.
