Give Claude more

Hand Claude a task, not just a question. Tackle routines, tangled ideas, and big projects.

01

Take tasks off your desk

Ask Claude for more than an answer: mine data, pull information together, or make a first draft. Get time back to make a call.

02

Turn ideas into something real

Bring in a half-formed idea and get back a polished deck, working prototype, financial model, or draft you can edit and put your name on.

03

Extend what you can do

Build on your ideas, clarify problems, uncover insights, expand logic, and take on work you couldn’t get to before.

Hand off tasks on the go or on a schedule, steer from anywhere, and edit anything before it goes out. See how people collaborate with Claude. Browse connectors for the tools you already use.

8:00 AMProduct

Keep up with meetings all day

Claude reads each transcript, pulls action items and owners into one list, posts it for the team in Slack, and follows up on opens before the next meeting on Google Calendar.

After each of my meetings this week, read the transcript and pull out action items and owners. Post a running list to my team channel and remind owners two days before the next meeting if their item’s still open.

Opus High
Splitting decisions from action items first
Google CalendarCheck the week’s meetings, next team sync Thursday
SlackPost the running list to #product-team
Now standing: after every meeting this week

Pull customer feedback from Slack, email, and support from the last week. Group it into themes with counts, tie each to a roadmap item, and post the digest to my team channel.

Opus High
Matching themes to roadmap items before counting
SlackRead 128 messages in #feedback, Aug 24–30
GmailRead 46 support threads and survey replies
Microsoft WordWrite the digest, what-to-watch first

Roll the H2 budget with the new headcount plan.

Opus High

There are two headcount plans in the folder — v3 is newer, but v2 still carries the contractor lines. Which is the plan of record?

v3. Contractors moved to the ops budget.

Google DriveOpen headcount-plan-v3.xlsx
Microsoft ExcelRe-phase H2, flag every cell I touched

Every Monday, pull last week’s web, ad, and channel numbers from Amplitude and BigQuery, compare to the week before, flag anything that moved more than 10%, and put it in a deck I can review before it goes out.

Opus High
Deciding which moves clear the 10% bar
AmplitudePull web views and sign-ups, Aug 17–23
Google BigQueryPull ad, email and social against Aug 10–16
Microsoft PowerPointBuild seven slides, one per channel
Now standing: Mondays before stand-up

Build a social set for the Fall Readout using our brand guidelines. Three 4:5 posts — a stat, a headline, and a trend — as one proof sheet.

Opus High
Reading the brand guidelines before designing anything
Google DriveOpen Brand-guidelines.pdf
Google DriveDeliver the proof sheet: three 4:5 posts

Read every reply in my Gmail label [survey] and the #brand-mentions Slack channel from the last 30 days. Group the feedback into themes, count how often each comes up, and tell me what to prioritize.

Opus High
Sorting replies from chatter before counting anything
GmailRead 214 replies in [survey], Jul 27 – Aug 25
SlackRead 183 mentions in #brand-mentions
Microsoft WordWrite the readout, priorities first

I’ve got a call with Meridian at 2 and I know nothing about it.

Opus High

There are three Meridians in the CRM — the health one has a meeting on your calendar today. Want the whole account history, or just what’s changed since the last call?

That one. Enough that I don’t look unprepared.

Working out which Meridian on today’s calendar, and who’s on the invite
SalesforcePull the account history and open deals
SlackRead the deal thread, Jun 30 – Aug 14
Microsoft WordWrite the brief

Put together the QBR for Northfield.

Opus High

Q2 just closed — that one, or the quarter in flight? And is this for their exec team or ours?

Q2. Ours.

Reading the closed quarter, not the live one
SalesforcePull seat and usage exports
Microsoft ExcelCompare against Q1
Microsoft PowerPointBuild five slides

Read my last week of call transcripts and notes, then update the matching Salesforce opportunities: next steps, notes, methodology, and competition. Show me the changes before saving.

Opus High
Matching five transcripts to three open opportunities
GongRead the week’s call transcripts and notes
Microsoft WordDraft 11 field updates, nothing saved

Pull the latest earnings transcript and 10-Q for Dunhollow. Extract guidance, key KPIs, and commentary, compare to last quarter, and build a comps table against these peers.

Opus High
Separating the price beat from the volume story
Google DriveRead the Q3 transcript and the 10-Q
Microsoft ExcelBuild the comps table against five peers
Microsoft PowerPointBuild the slide, comps table behind it

Here are this month’s regional actuals exports. Reconcile them into one summary, flag any variances against budget, and note anything that doesn’t tie out.

Opus High
Two exports, two different shapes — mapping them first
Microsoft ExcelRead the NA and EMEA actuals
Microsoft ExcelConvert EMEA at the July average, 1.088
Microsoft ExcelConsolidate and flag three variances

Roll the H2 budget with the new headcount plan.

Opus High

There are two headcount plans in the folder — v3 is newer, but v2 still carries the contractor lines. Which is the plan of record?

v3. Contractors moved to the ops budget.

Google DriveOpen headcount-plan-v3.xlsx
Microsoft ExcelRe-phase H2, flag every cell I touched

Check this job description against our leveling guide. Give me back an edited version and an interview kit.

Opus High
Reading the draft against the guide, clause by clause
Google DriveCheck the draft against leveling guide v4
Microsoft WordMark seven changes, three leveling, four fairness
Microsoft WordAdd the interview kit

Turn the engagement survey export into the exec readout, same shape as last wave.

Opus High
Using the People readout skill, so the shape matches last wave
Google DriveRead 612 responses and 384 comments
Microsoft PowerPointCode the comments, build five slides

Run the merit analysis on this comp data against the budget, then generate a comp letter for each employee from the template.

Opus High
Working out which increases sit above guideline
Microsoft ExcelRun 751 eligible staff against the 3.0% pool
Microsoft ExcelFlag seven rows, hold four decisions
Microsoft WordDraft 738 comp letters

Research case law on this issue in our jurisdiction. Verify citations against CourtListener, summarize the controlling precedent, and draft a memo on how it applies to our matter.

Opus High
Reading the cases before citing them, not the other way round
CourtListenerPull the cases, verify all three citations
Microsoft WordDraft the memo, precedent first

Pull every document tagged to the witness in Everlaw, build a chronology of key events, and put deposition questions in a spreadsheet, organized by topic, one row per question, with the supporting document cited and a column to mark each one covered.

Opus High
Chronology first — the questions fall out of the timeline
EverlawRead 187 tagged documents, Jun 2024 – Jul 2025
Microsoft ExcelLay out 19 questions across five topics

The Northfield MSA came back. Check it against our playbook and mark it up.

Opus High
v2 differs from v1 in nine places — six of them substantive
Google DriveOpen Legal/Playbook.docx
Microsoft WordRedline four clauses, flag two the playbook doesn’t cover

After each of my meetings this week, read the transcript and pull out action items and owners. Post a running list to my team channel and remind owners two days before the next meeting if their item’s still open.

Opus High
Splitting decisions from action items first
Google CalendarCheck the week’s meetings, next team sync Thursday
SlackPost the running list to #product-team
Now standing: after every meeting this week

Pull customer feedback from Slack, email, and support from the last week. Group it into themes with counts, tie each to a roadmap item, and post the digest to my team channel.

Opus High
Matching themes to roadmap items before counting
SlackRead 128 messages in #feedback, Aug 24–30
GmailRead 46 support threads and survey replies
Microsoft WordWrite the digest, what-to-watch first

Connect to my analytics data and build a product metrics dashboard: DAU/WAU, weekly retention, funnel conversion, and feature adoption. Explain any trends I should pay attention to this week.

Opus High
Checking this week against last before charting
Google BigQueryPull DAU/WAU, retention and funnel, Aug 24–30
Google SheetsRead the feature-adoption export
Build the dashboard, one chart per metric

8:00 AM · Finance

Build a comps table ahead of a meeting in minutes

Claude pulls the transcript and filing, extracts guidance and KPIs, compares to consensus, and hands you a PowerPoint slide with the comps table in Excel behind it.

Pull the latest earnings transcript and 10-Q for Dunhollow. Extract guidance, key KPIs, and commentary, compare to last quarter, and build a comps table against these peers.

Opus High
Separating the price beat from the volume story
Google DriveRead the Q3 transcript and the 10-Q
Microsoft ExcelBuild the comps table against five peers
Microsoft PowerPointBuild the slide, comps table behind it

11:00 AM · Finance

Reconcile every region in one summary before lunch

Keep your data clean. Ask Claude to reconcile regional exports, each in their own format, into one consolidated summary in Claude for Excel with variances flagged for review.

Here are this month’s regional actuals exports. Reconcile them into one summary, flag any variances against budget, and note anything that doesn’t tie out.

Opus High
Two exports, two different shapes — mapping them first
Microsoft ExcelRead the NA and EMEA actuals
Microsoft ExcelConvert EMEA at the July average, 1.088
Microsoft ExcelConsolidate and flag three variances

12:00 PM · Finance

Update your H2 budget for your leadership check-in

Keep your budget up to date. Work with Claude to roll H2 numbers forward with a new headcount plan in Claude for Excel, and it flags every changed cell with notes.

Roll the H2 budget with the new headcount plan.

Opus High

There are two headcount plans in the folder — v3 is newer, but v2 still carries the contractor lines. Which is the plan of record?

v3. Contractors moved to the ops budget.

Google DriveOpen headcount-plan-v3.xlsx
Microsoft ExcelRe-phase H2, flag every cell I touched

“I gave Claude a call transcript, a couple of knowledge-based articles, and the first output was amazing. It genuinely felt like it was my voice. I felt that I was working with a strategic partner.

We had a hospitality business that was struggling with their revenue in terms of where can we find cost savings? Claude was able to take the reporting from the historical standpoint and say, here’s where we see your best performing weekends. Here are the weekends that were not performing as well. That is something so far beyond my typical role as a CSM. My customers are saying like, this is the best conversation I’ve ever had with HubSpot.”

Sarah Caruthers

Senior Customer Success Manager, HubSpot

00:00 / 00:38

01

You don’t need the right words

Say what you need, like you’d tell a colleague. Claude works out the steps, flags when it needs your attention, and hands back the file.

02

You have control and the final say

In Word and Excel, changes show as tracked edits or highlighted cells so you review. Claude cites sources and asks before it acts, if you prefer.

03

You don’t need to start over

Claude keeps context, projects, and preferences, repeats a saved skill your way, and runs a scheduled task without being asked.

Get it done

  • Quick answers or long tasks — Ask something quick, or hand off a long, complex task that keeps working after you close your laptop.
  • Parallel tasks — Run several tasks with Claude at the same time.
  • Frontier intelligence — Access to Claude’s latest models for reasoning, coding, and writing.
  • Scheduled tasks — Set up work Claude runs again on a schedule you choose.
  • Voice — Talk to Claude instead of typing.
  • Finished, editable work — Get editable, polished files, ready for your review.
  • Artifacts — Shareable, on-brand designs, slides, and documents. Edit yourself or tell Claude what to change.
  • Interactive visuals — Build charts, diagrams, and interactive visuals right in the conversation.

Access tools

  • The web — Search the web for current information.
  • Connected apps — Connect the apps you already use, including interactive MCP apps.
  • Files and folders — Work with the files and folders already on your desktop.
  • Browser use — Browse and act on the web through Claude in Chrome and the built-in browser.
  • Computer use — See and use your screen (beta).

Make it yours

  • Skills — Teach Claude new skills, record them, and share with your team.
  • Plugins — Add plugins from the marketplace to extend what Claude can do.
  • Custom plugins and MCPs — Build your own plugins and MCPs, including local desktop extensions.

Stay in control

  • Permissions control — Turn on permissions settings so Claude shows its plan and waits for your approval. Redirect or stop anytime.
  • Access controls — Claude is designed to work in the folders and tools you allow, and by default asks before permanently deleting files.
  • Administrative tools for Team and Enterprise — Admins set access by team, manage spend limits, and control tool permissions by department. Activity streams to your SIEM through OpenTelemetry.
  • Cloud providers — Use a Claude account, or your own cloud provider: Access Claude through Amazon Bedrock, Gemini Enterprise Agent Platform, or Microsoft Foundry.

Work where you want

  • Desktop, web, mobile — Use Claude on the web, on desktop, or on your phone.
  • Claude in Chrome — Claude lives inside Chrome, ready wherever you browse.
  • Claude for Microsoft 365 — Claude lives inside the Microsoft 365 apps you already use.
  • Claude Tag — Work with Claude directly in Slack. Tag Claude and it gets things done. Available on Team and Enterprise plans.

Don’t start over

  • Memory — Remember context from past conversations.
  • Projects — Keep context, instructions, and files organized by project.
  • Instructions for Claude — Set preferences that apply across every conversation.

I'm in and I need to make the .

Earnings comps preview
Month-end close preview

What is Claude?

Claude is more than an AI assistant: it’s a helpful, intuitive, and powerful collaborator you can put to work on real tasks, not just questions. Point it to files and tools you want it to access, give it a goal or an outcome you want in plain language, and it gets to work. It can produce real files like documents, spreadsheets, and slides that you review, edit, and sign off on.

What kind of work can I hand off?

Claude can take on a wide range of work: it can handle routine work like updating metrics, consolidating feedback or data to surface what really needs your opinion, or large projects like audits. Other common use cases include first drafts and editing; creating briefs from meeting notes or account records; reconciling disparate data from different sources and pulling it into a spreadsheet or dashboard; pulling information into slides and presentations, and much more. Not sure where to start or what it can do? Ask Claude.

Claude also works directly in other apps like Slack via Claude Tag, Microsoft 365 services, and on the web through Claude in Chrome. For coding, visit Claude Code.

What happened to Claude Cowork?

Claude Cowork and chat are now integrated within Claude.ai. Everything is where you left it: your chats, projects, artifacts, connectors, and skills. Open the app and pick up where you left off.

What apps does Claude work with?

Claude connects with many tools, databases, and applications to do more relevant work through connectors. Visit the Connectors page to see if the service you want to use is available.

What kind of files can Claude read, create, edit, and analyze?

Claude can understand the following file types:

  • Documents and text: Word documents (.docx, .doc), PDF files (.pdf), Plain text (.txt), Markdown (.md), HTML (.html), JSON (.json), CSV (.csv), TSV (.tsv)
  • Spreadsheets: Excel files (.xlsx, .xls, .xlsm)
  • Presentations: PowerPoint files (.pptx, .ppt)
  • Images: Common formats like .png, .jpg, .jpeg, .gif, .svg, .webp
  • Data and config: YAML (.yaml, .yml), XML (.xml), TOML (.toml)
  • Notebooks: Jupyter notebooks (.ipynb)
  • Code files: Pretty much any programming language: Python (.py), JavaScript (.js), TypeScript (.ts), React (.jsx, .tsx), Java, C/C++, Go, Rust, Ruby, PHP, SQL, shell scripts, etc.
  • You can also use Connectors to view additional files.
Do I need the desktop app?

No. Claude runs on web and mobile (iOS and Android). The desktop app is available for macOS, Windows, Windows (arm 64) and adds what web and mobile can’t reach: the folders and applications on your own computer. If that’s where your work lives, start there. To explore all app options, visit the Download page.

Can I assign tasks from my phone?

Yes. Start a task from your phone, and Claude keeps working in the cloud even when your laptop is closed. Check in, redirect, or review the result from anywhere. Available in Pro, Max, Ultra, and Team plans automatically. Enterprise plans can opt in.

How much does Claude cost?

Claude plans are available for personal, team, and enterprise use and all offer varying usage and cost. To choose a plan that’s right for you, visit the Pricing page.

Claude works with you to tackle your most complex challenges.