@Claude

Tag Claude in Slack

@Claude reads threads, understands full context, and reacts in real time so your team moves forward together. Bring Claude into your channel.

Available for Claude Enterprise and Team customers in Slack.

Coming soon to Microsoft Teams

Tag @Claude in Teams, where it will read the conversation, understand context, and respond in real time.

Tag Claude into any thread in Slack, no matter how long or messy. It reacts to context, decisions, or open questions to help busy teams get more done.

Tag it in — interactive demoInteractive demo — open this page on a larger screen to try it

Tag it in

@Claude in any thread or channel and it picks up the context everyone already shares. Ask it to run the numbers, file a ticket, or organize a chaotic chat into action items. It reads the room and does the work.

Set a schedule or let it run long tasks — interactive demoInteractive demo — open this page on a larger screen to try it

Set a schedule or let it run long tasks

Give @Claude standing instructions and it works without a mention now or in the future. Ask it to watch a channel, run a weekly digest, flag anything urgent, or page the right person.

It jumps in, and can tag you back — interactive demoInteractive demo — open this page on a larger screen to try it

It jumps in, and can tag you back

@Claude doesn't wait to be asked. It surfaces the thread that went quiet, posts when the deploy is live, and flags the decision that needs your call.

Tag it in — interactive demoInteractive demo — open this page on a larger screen to try it
Set a schedule or let it run long tasks — interactive demoInteractive demo — open this page on a larger screen to try it
It jumps in, and can tag you back — interactive demoInteractive demo — open this page on a larger screen to try it

Claude in Slack can share work in the format your team needs, right in the thread.

Watch what matters — interactive demoInteractive demo — open this page on a larger screen to try it

Watch what matters

@Claude can manage work in the channels your team never had bandwidth for: monitoring backlogs, triaging alerts, and surfacing what needs a human to review, so work that keeps getting pushed out can finally be completed.

See what @Claude can do for your team.

Customizable identities for granular governance

The longer Claude works with your team, the more it understands how your organization thinks, how decisions get made, and who owns what.

Memory across threads and days within a channel

Context can draw on previous conversations and channel-scoped memory. What happened in Monday's standup can still be referenced on Thursday, without anyone repeating it.

A shared resource in your channel

Claude surfaces what matters to the whole channel, not just the person who asked. Everyone sees the work, and anyone can build on it

Proactive action instead of asking

Set a standing instruction once. Claude watches the channel, runs routines, flags what's urgent, and tags you back when something needs a decision.

In the work and tools with you

Shape how Claude works in each channel with skills and instructions. Give it access to tools and data to take action on your behalf and post results.

Runs tasks that take days

Hand Claude a complex task and it works while you move on to other projects. It follows up, asks for input, or comes back when it's done.

Configure tools with an API using Agent Identity. Claude can query, act, and report back in the thread where the work is happening.

Claude acts under its own identity in your systems. Admins configure access once; everyone else just types @Claude.

Customizable identities for granular governance

Claude has its own account in your systems, not a borrowed login. Every credential’s use is logged, so "what did Claude do, and who asked for it?" always has an answer.

Add it per channel

Decide which tools Claude can reach and read. Confine sensitive connectors to a single private channel or enable broader access for specific tools and resources. Adjust any time from the admin console.

Claude Tag | Add @Claude in any Slack thread